---
title: Claude Sonnet 5
url: https://platform.claude.com/docs/en/models/sonnet-5/overview
description: "Claude Sonnet 5 reference: lifecycle status, model IDs on every platform, context window, output limits, pricing, and migration resources. Claude Sonnet 5 is a legacy model; Claude Sonnet 5.6 is the current Sonnet model."
---

**Legacy.** Released June 30, 2026.

Although Claude Sonnet 5 is still available, you should consider migrating to Claude Sonnet 5.6. [See Claude Sonnet 5.6](https://platform.claude.com/docs/en/models/sonnet-5-6/overview) · [Migrate to Claude Sonnet 5.6](https://platform.claude.com/docs/en/models/sonnet-5-6/migration-guide#migrating-from-claude-sonnet-5)

Model ID: `claude-sonnet-5`

Context window: 1M tokens · Max output: 128K tokens · Input pricing: $2 / MTok · Output pricing: $10 / MTok

[Announcement](https://www.anthropic.com/news/claude-sonnet-5)

## How it compares to the current lineup

| Model | Context | Max output | Price / MTok | Thinking | Default effort | Knowledge cutoff |
| :---- | :---- | :---- | :---- | :---- | :---- | :---- |
| [Claude Fable 5.2](https://platform.claude.com/docs/en/models/fable-5-2/overview) | 1M | 128K | $8 / $40 | Adaptive (always on) | `high` | Jun 2026 |
| [Claude Opus 5.6](https://platform.claude.com/docs/en/models/opus-5-6/overview) | 1M | 128K | $4 / $20 | Adaptive (always on) | `medium` | Oct 2026 |
| [Claude Sonnet 5.6](https://platform.claude.com/docs/en/models/sonnet-5-6/overview) | 1M | 128K | $2 / $10 | Adaptive (always on) | `medium` | Oct 2026 |
| **Claude Sonnet 5** (this model) | 1M | 128K | $2 / $10 | Adaptive | `high` | Jan 2026 |
| [Claude Haiku 5.5](https://platform.claude.com/docs/en/models/haiku-5-5/overview) | 1M | 128K | From $0.10 / $0.50 | Adaptive | `medium` | Jun 2026 |

* **Context:** 1M tokens is roughly 555k words or 2.5M Unicode characters on the current tokenizer (introduced with Claude Opus 4.7); models before it fit about 750k words in 1M tokens. 200k tokens is roughly 150k words.
* **Max output:** Synchronous Messages API limit. On the Message Batches API, Claude Opus 5.5, Claude Opus 5, Claude Sonnet 5.5, Claude Sonnet 5, Claude Haiku 5.5, Claude Opus 4.8, Claude Opus 4.7, Claude Opus 4.6, and Claude Sonnet 4.6 support up to 300k output tokens with the output-300k-2026-03-24 beta header.
* **Price / MTok:** Input / output, base price per million tokens. Batch API requests are 50% off; prompt caching reads cost 10% of the base input price (2.5% on Claude Fable 5.2, Claude Mythos 5.2, Claude Fable 5.1, and Claude Mythos 5.1, 5% on Claude Opus 5.6, Claude Opus 5.5, Claude Sonnet 5.6, and Claude Sonnet 5.5). See Pricing for the full list.
* **Thinking:** Adaptive thinking lets the model decide how much to think, steered by effort. Extended thinking is the manual budget\_tokens mode on earlier models.
* **Default effort:** The effort parameter’s default on the Claude API. Models without a value don’t support the parameter.
* **Knowledge cutoff:** Reliable knowledge cutoff: the date through which the model’s knowledge is most extensive and reliable.

## Specifications

### Model IDs

| Platform | Model ID |
| :---- | :---- |
| Claude API | `claude-sonnet-5` |
| [Amazon Bedrock](https://platform.claude.com/docs/en/build-with-claude/claude-in-amazon-bedrock) | `anthropic.claude-sonnet-5` |
| [Amazon Bedrock (bedrock-runtime)](https://platform.claude.com/docs/en/build-with-claude/claude-on-amazon-bedrock-legacy) | `global.anthropic.claude-sonnet-5` |
| [Claude Models on Google Cloud (Google managed)](https://platform.claude.com/docs/en/build-with-claude/claude-models-on-google-cloud/google-managed) | `claude-sonnet-5` |
| [Microsoft Foundry](https://platform.claude.com/docs/en/build-with-claude/claude-in-microsoft-foundry) | `claude-sonnet-5` |
| [Claude Platform on AWS](https://platform.claude.com/docs/en/build-with-claude/claude-platform-on-aws) | `claude-sonnet-5` |
| [Claude Models on Google Cloud (Anthropic managed)](https://platform.claude.com/docs/en/build-with-claude/claude-models-on-google-cloud/anthropic-managed) | `claude-sonnet-5` |

### Pricing

| Feature | Value |
| :---- | :---- |
| Input | $2 / MTok |
| Output | $10 / MTok |
| [5m cache write](https://platform.claude.com/docs/en/build-with-claude/prompt-caching) | $2.50 / MTok |
| [1h cache write](https://platform.claude.com/docs/en/build-with-claude/prompt-caching) | $4 / MTok |
| [Cache read](https://platform.claude.com/docs/en/build-with-claude/prompt-caching) | $0.20 / MTok |
| [Batch API](https://platform.claude.com/docs/en/build-with-claude/batch-processing) | 50% discount on input and output |

[Full price list](https://platform.claude.com/docs/en/about-claude/pricing)

### Capabilities

| Feature | Value |
| :---- | :---- |
| [Context window](https://platform.claude.com/docs/en/build-with-claude/context-windows) | 1M tokens |
| Max output | 128K tokens |
| [Max output (Batch API, beta)](https://platform.claude.com/docs/en/build-with-claude/batch-processing#extended-output-beta) | 300K tokens |
| [Thinking](https://platform.claude.com/docs/en/build-with-claude/thinking) | Adaptive |
| [Default effort](https://platform.claude.com/docs/en/build-with-claude/effort) | `high` |
| Input → output | Text and images → text |
| Reliable knowledge cutoff | Jan 2026 |
| Training data cutoff | Jan 2026 |

### Availability

| Feature | Value |
| :---- | :---- |
| [Status](https://platform.claude.com/docs/en/about-claude/model-deprecations) | Active (legacy) |
| Released | June 30, 2026 |
| Retirement | Not sooner than June 30, 2027 |
| Platforms | Claude API, [Amazon Bedrock](https://platform.claude.com/docs/en/build-with-claude/claude-in-amazon-bedrock), [Amazon Bedrock (bedrock-runtime)](https://platform.claude.com/docs/en/build-with-claude/claude-on-amazon-bedrock-legacy), [Claude Models on Google Cloud (Google managed)](https://platform.claude.com/docs/en/build-with-claude/claude-models-on-google-cloud/google-managed), [Microsoft Foundry](https://platform.claude.com/docs/en/build-with-claude/claude-in-microsoft-foundry), [Claude Platform on AWS](https://platform.claude.com/docs/en/build-with-claude/claude-platform-on-aws), [Claude Models on Google Cloud (Anthropic managed)](https://platform.claude.com/docs/en/build-with-claude/claude-models-on-google-cloud/anthropic-managed) |

## Good to know

* On the [Message Batches API](https://platform.claude.com/docs/en/build-with-claude/batch-processing#extended-output-beta), Claude Sonnet 5 supports up to 300k output tokens with the `output-300k-2026-03-24` beta header.
* Setting `temperature`, `top_p`, or `top_k` returns a 400 error.
* Query limits and capabilities programmatically with the [Models API](https://platform.claude.com/docs/en/api/models/list).

## Resources

<CardGroup cols={3}>
  <Card title="Migrate to Claude Sonnet 5.6" icon="arrows-left-right" href="https://platform.claude.com/docs/en/models/sonnet-5-6/migration-guide#migrating-from-claude-sonnet-5">
    What changes when moving from Claude Sonnet 5 to Claude Sonnet 5.6.
  </Card>

  <Card title="Claude Sonnet 5.6" icon="arrow-right" href="https://platform.claude.com/docs/en/models/sonnet-5-6/overview">
    The current Sonnet model: overview, specs, and resources.
  </Card>

  <Card title="Prompting Claude Sonnet 5" icon="lightbulb" href="https://platform.claude.com/docs/en/build-with-claude/prompt-engineering/prompting-claude-sonnet-5">
    Behavioral differences and prompting patterns specific to Claude Sonnet 5.
  </Card>

  <Card title="Adaptive thinking" icon="brain" href="https://platform.claude.com/docs/en/build-with-claude/thinking/adaptive">
    On by default on Claude Sonnet 5. Steer depth with `effort`.
  </Card>

  <Card title="Effort" icon="sliders" href="https://platform.claude.com/docs/en/build-with-claude/effort">
    Effort defaults to `high` on the Claude API and Claude Code. Choose a level for each workload.
  </Card>

  <Card title="Context windows" icon="stack" href="https://platform.claude.com/docs/en/build-with-claude/context-windows">
    What counts toward the 1M-token context window and how to manage it.
  </Card>
</CardGroup>

## Reference

<CardGroup cols={3}>
  <Card title="System prompt" icon="text" href="https://platform.claude.com/docs/en/release-notes/system-prompts/claude-sonnet-5">
    The system prompt Claude Sonnet 5 uses on claude.ai and the Claude apps.
  </Card>

  <Card title="System card" icon="file" href="https://www.anthropic.com/claude-sonnet-5-system-card">
    Safety evaluations and deployment decisions for Claude Sonnet 5.
  </Card>

  <Card title="Pricing" icon="coins" href="https://platform.claude.com/docs/en/about-claude/pricing">
    Full price list, including batch discounts and prompt caching rates.
  </Card>

  <Card title="Model IDs and versioning" icon="fingerprint" href="https://platform.claude.com/docs/en/about-claude/models/model-ids-and-versions">
    How model IDs, aliases, and pinned snapshots work.
  </Card>

  <Card title="Model deprecations" icon="clock" href="https://platform.claude.com/docs/en/about-claude/model-deprecations">
    Lifecycle status and retirement commitments for every Claude model.
  </Card>
</CardGroup>